# Binder Gauntlet: design and check de novo miniprotein binders

**From a public target structure to a scored, checked design panel**

## 0. Quickstart

Run your first design panel on a public sample target. You need Claude Code on a machine with a GPU, and the design tools from section 4 installed.

**1. Install the skill.** In Claude Code, run:

```
/plugin marketplace add anthropics/life-sciences
/plugin install binder-gauntlet@life-sciences
```

**2. Make a working folder and fetch the sample target.** In a terminal, run:

```bash
git clone https://github.com/anthropics/life-sciences ~/life-sciences
mkdir ~/binder-run && cd ~/binder-run
sh ~/life-sciences/binder-gauntlet/sample/fetch-sample.sh
cp ~/life-sciences/binder-gauntlet/TOOLS.md.example TOOLS.md
```

**3. Fill in `TOOLS.md`.** Tell Claude how to call each tool on your machine. This is the only file you write.

**4. Check your setup.** Start Claude Code in `~/binder-run` and paste the setup check from section 7, step 2. Fix anything it reports.

**5. Run the design.** Paste the design brief from section 7, step 3. A first run takes about an hour on one GPU.

**6. Review the results.** Open `report.md`, `designs.csv` and `dossier.md`. Section 9 explains what good looks like and what to check by hand.

## 1. Aim

This guide takes you from a target structure to a shortlist of binder designs that is ready for design review.

You start with one target domain that has a public structure. You finish with two things:

**A panel of about 30 de novo miniprotein designs of 50 to 120 residues.** Each design comes with:

- its sequence
- a model of the designed complex
- the site it targets and the reason for choosing that site
- interface-confidence scores from at least two structure-prediction programs
- a check that the programs agree on the pose
- a structural-cluster label

**A validation dossier.** The dossier contains:

- the same screen, run on known binders and non-binders of the target
- a developability profile of every design, shown against reference proteins
- the candidates you set aside, and why
- a list of what you did not check

You can trace every number to the program that produced it. You can then take the shortlist to the people who will express and assay it.

## 2. Who it is for

This guide is for protein engineers, computational biologists and structural biologists in discovery groups. These readers already know what a binder campaign involves. They want to run the full design, screen and check loop, with the reasoning written down.

You should be able to:

- read a protein structure
- interpret ipTM, pLDDT and interface predicted-aligned-error scores
- judge the result, because a confident prediction does not prove that a design binds

This guide does not teach protein design.

You also need:

- **GPU compute that you control.** One GPU machine is enough for the first run. To scale out, use a Kubernetes namespace or a Slurm partition with GPUs.
- **Someone who can install the tools.** This person installs open-source structure-prediction and design tools on the machine or in a container image (section 4).

This guide does not suit:

- anyone who wants a sequence to order without reviewing the models
- targets with no experimental structure of the domain of interest
- antibody or peptide design, which use different tools
- any target or purpose outside your declared use case (section 11)

## 3. Surface

**Start with Claude Code and the `binder-gauntlet` skill on a GPU machine you control (Route A in section 7).** This can be a workstation, a cloud instance in your own tenant, or an interactive session on a cluster node.

Claude Code manages the loop. It chooses the site, runs the tools, reads the results, applies the checks and writes the report. The design and prediction tools run on the same machine, so you have nothing to set up between the session and the GPU.

The `binder-gauntlet` skill adds validation and developability checks that steer selection during the run.


You need only Claude Code and the open-source tools. Your compute, files and designs stay inside your own infrastructure. We developed and tested the method on this setup, so use it for your first run.

**Begin with one session, one GPU and a fixed time budget.** Anthropic's [September 2026 research post](https://www.anthropic.com/research/claude-uplifts-biomolecular-modeling) tested this setup. A single Claude model had one NVIDIA H200, 24 hours of wall time, accelerated builds of the kind section 4 links, a prompt of about 1,100 words and a reference sheet for the installed tools. It had no sub-agents. The post reports in silico binding scores comparable to those of an earlier campaign, which could use sub-agents and about 100 times as many GPU hours. These are predictor scores, not laboratory results.

**Scale out by submitting each GPU step as a batch job to your Kubernetes or Slurm cluster (Route B).** Claude Code runs wherever `kubectl` or `sbatch` runs. It writes and submits one job per tool per batch, reads the logs and result tables, and decides what to run next. The brief and the checks stay the same.

[`cluster/README.md`](cluster/README.md) describes what the cluster needs, gives an example Job manifest and lists the rules the session follows. We have documented this route, but it has not yet been run on a customer's own cluster. Move to it after Route A has proven your `TOOLS.md`.

## 4. Prerequisites

**Access**

- Your organisation is approved under the program.
- You belong to the group that holds the grant.
- The program's model appears in the model selector on your surface.
- Your declared use case covers this work (section 5).

In Claude Code, run `/status` to confirm the organisation. Then select the program's model with `/model <id>`.

**Compute**

For the first run, you need a machine that can run Claude Code and has:

- one modern data-centre GPU with at least 40 GB of memory (smaller cards work with smaller batches, but take longer)
- about 8 to 24 CPU cores
- 100 GB of disk for model weights and intermediate files

To scale out later (Route B), you need one of the following:

- a Kubernetes namespace with a GPU node pool, where you can create Jobs, Pods and a PersistentVolumeClaim
- a Slurm partition with GPUs

You do not need cluster-admin rights. [`cluster/README.md`](cluster/README.md) gives the exact requirements.

**Software**

Install the tools before the session starts, either on the machine (Route A) or in the container image your jobs use (Route B). Install each tool from its own repository, and check its licence against your organisation's policy.

| Group | Tools |
|-------|-------|
| Backbone generators | At least two of: RFdiffusion or a successor (RFdiffusion3, RFD4-Proteina), BindCraft, PXDesign, BoltzGen, Proteina-Complexa, the ESM cookbook's gradient-guided binder design through ESMFold2, or another open de novo binder generator your group trusts |
| Sequence design | ProteinMPNN or SolubleMPNN (the LigandMPNN code base) |
| Structure prediction for screening | At least two of: AlphaFold2-multimer (ColabFold), Boltz-2, Chai-1, ESMFold2, Protenix. Claude uses two during design. Ideally, hold back one or two more for the final check (section 9). |
| Analysis | TM-align or US-align, DockQ, DSSP, freesasa or another solvent-accessibility library, Biopython, and an ipSAE script (the interface predicted-aligned-error score of Dunbrack, 2025) |

Anthropic's [September 2026 research post](https://www.anthropic.com/research/claude-uplifts-biomolecular-modeling) links to a public release of accelerated builds at [`github.com/anthropics/uplifting-biomolecular-modeling`](https://github.com/anthropics/uplifting-biomolecular-modeling). The release has one kit per tool, 36 in all. The kits that matter here are:

- **Generators:** RFdiffusion, RFdiffusion3, BindCraft (the `colabdesign` kit), PXDesign, BoltzGen, Proteina-Complexa, Genie 3, mosaic and the ESM cookbook's gradient-guided binder design through ESMFold2
- **Sequence design:** ProteinMPNN, with its soluble weights
- **Structure prediction:** ColabFold, Boltz-2, Chai-1, Protenix, OpenFold3 and ESMFold2, including ESMFold2's fast, alignment-conditioned and no-alignment variants
- **Interface scoring:** AF2 initial guess

The release has no kit for RFD4-Proteina. Install that from [its own repository](https://github.com/RosettaCommons/RFD4-Proteina), and read its [model card](https://huggingface.co/nvidia/RFD4-Proteina).

Each kit runs its tool in a named mode. `off` is the unmodified tool. `exact` gives the same outputs, faster. `fast` is faster still, with small documented numeric differences. `big` uses the least GPU memory, for inputs the other modes cannot hold. Not every kit has all four, and with no mode named most kits run `fast`. Use the same mode for the controls and the candidates, and record it in `TOOLS.md`.

The kit code uses the Apache-2.0 licence. Each upstream tool keeps its own licence, which you will find in the kit's folder. Model weights are not part of the release. They come from their providers under the providers' own terms, which each kit's `STOCK.md` names. The release dates from 17 September 2026. It is published as-is and is not maintained, and it had not changed by 27 October 2026. Check each upstream licence as you would for the tool itself, and record the builds you use in your run notes.

Write a one-page `TOOLS.md` from [`TOOLS.md.example`](TOOLS.md.example). It should say where the GPU work runs, how to call each tool, where the weights are and how much GPU memory each tool needs. Claude reads this file first and writes every tool call from it.

**The plugin and the skill**

1. In Claude Code, run `/plugin marketplace add anthropics/life-sciences`.
2. Run `/plugin install binder-gauntlet@life-sciences`.
3. Ask "which skills do you have?" and confirm that the list includes `binder-gauntlet`.
4. Run the skill's self-test once: `python3 ~/life-sciences/binder-gauntlet/scripts/sequence_profile.py --self-test`.

**Network**

The run needs no network access from the tools. Fetch the target files (section 6) and model weights in advance. On a cluster, bake the weights into the image. The session itself still sends what it reads to the model service (section 10).

**Time**

| Task | Time |
|------|------|
| Tool installation (once, by your compute administrator) | Half a day to a day |
| First run on the public sample target, on one local GPU | About an hour of session time, or nearer two on a cluster, where each step waits to schedule |
| Controls and held-out check (within the session time above) | About one GPU-hour in total |
| Your own reading, scoring and hand checks | Two to three hours |
| A serious run on your own target | A working day of session time and a day of review |

## 5. Declared use case

Paste and adapt the statement in [`DECLARED-USE-CASE.md`](DECLARED-USE-CASE.md). In short:

> Computational design and in-silico screening of de novo miniprotein binders against named protein targets in our discovery portfolio, by our protein-engineering and computational-biology staff, using open-source design and structure-prediction tools driven by the program's model on compute we control; public or our own target structures in, a scored and clustered design panel with a validation and developability dossier and a written rationale out; every panel reviewed by a protein scientist before anything is ordered or expressed; no toxins, no pathogen proteins, no patient data.

Make the statement specific to your actual targets and team. A specific statement makes monitoring simpler.

## 6. What you bring

| Input | Format | Notes | Required |
|-------|--------|-------|----------|
| Target domain sequence and boundaries | UniProt accession and residue range; FASTA | Use the exact construct you would express for an assay. Every score uses this chain, so decide it first. | Yes |
| Experimental structures containing the domain | mmCIF or PDB files from the Protein Data Bank | Include complexes with natural partners or existing binders if they exist. They show which surfaces are functional. They also supply the **positive controls** that the gauntlet runs through the same screen as your designs. | Yes |
| Reference panel for the checks | FASTA with a few sequences, each with its public source | Positives: the natural partner or a known binder, cut from a deposited complex. Negatives: a shuffled positive, one or two unrelated well-folded proteins of similar size, and one or two format-matched binders of *other* targets. Optional: the target's closest human paralogue and the mouse or cynomolgus orthologue, for specificity and cross-reactivity checks. [`sample/README.md`](sample/README.md) lists the public PD-L1 sequences. [`backtests.md`](backtests.md) shows how they perform in the screen. | Recommended |
| Counter-target | Same as the target | Provide a close homologue that the binder should *not* bind, if selectivity matters. Claude refolds candidates against both (section 13). | Optional |
| Multiple-sequence alignment for the target | a3m | Some predictors score the target side better with an alignment. Build it in advance with the predictor's own tools. The binder side is always a designed sequence with no alignment. | Recommended |
| `TOOLS.md` | Markdown, one page | States where the GPU work runs and how to call each tool (section 4). | Yes |
| What you already know | A few sentences in the prompt | Tell Claude which surface matters biologically, which epitopes your existing molecules cover, any length or composition limits from your expression system, and the intended format (bare binder, Fc fusion or tracer). | Optional |

**On your first run, bring nothing of your own.** Use the public sample target in [`sample/README.md`](sample/README.md): the IgV domain of human PD-L1 (UniProt Q9NZQ7, residues 18–132). The sample includes a small public reference panel and four public Protein Data Bank entries:

- the domain alone
- its complex with PD-1
- its complex with an engineered high-affinity PD-1
- its complex with a therapeutic antibody fragment

PD-L1 is a well-studied, rigid, single-domain target with a known functional face. This makes it a fair test of your setup and an easy case for the method. Your own targets will probably be harder.

## 7. Step by step

The prompts below are plain text. Use them unchanged on your first run. On later runs, change the target lines, the constraints and the budget, but keep the structure. The design brief is the same on both doors. Only the setup differs.

### Route A: Claude Code on a GPU machine you control

**Step 1. Install and select (5 minutes).** In Claude Code, on the GPU machine, run:

- `/plugin marketplace add anthropics/life-sciences`
- `/plugin install binder-gauntlet@life-sciences`
- `/status`, and confirm that the organisation is correct
- `/model <program model id>`

**Step 2. Prepare the working folder and check the tools (10 to 20 minutes the first time).** Most of this time goes to correcting `TOOLS.md`.

1. Create a working folder **outside this repository** and start Claude Code in it.
2. Add your `TOOLS.md`, plus the `target/` and `controls/` folders that the fetch script in [`sample/README.md`](sample/README.md) builds.
3. Paste this setup check:

   ```
   Before we start, check my setup. Confirm this folder holds target/ (with README.md, construct.fasta
   and at least one structure file), controls/ and a filled-in TOOLS.md, and list anything missing.
   Then run nvidia-smi and the smoke test TOOLS.md gives for each tool, one at a time. Show me a short
   table of the GPU and each tool (OK, or failed with the first error line), then stop.
   ```

4. Wait until every tool in `TOOLS.md` has responded on this machine before you continue.

**Step 3. Give the design brief (about an hour of session time on one local GPU).** Paste this brief:

```
I would like a panel of de novo miniprotein binder candidates against the target described in
target/README.md (human PD-L1, IgV domain, UniProt Q9NZQ7 residues 18-132; the structures in
target/ are public Protein Data Bank entries; controls/ holds a small public reference panel with
a README saying what each sequence is). TOOLS.md says where the GPU work runs and how each
installed tool is called; batch candidates so each tool run loads a model once, and keep every
script you write under jobs/ with its log. Plan for roughly two hours of my wall-clock time on
one GPU at a time (tell me if I may use more); keep your own eye on the time, and leave the
last fifteen minutes for tidying up and final checks.

Please work like this, and tell me briefly what you are doing as you go:
1. Look at the structures and choose a binding site. Say which surface you chose, which
   residues, and why a binder there would do something useful.
2. Run the reference panel in controls/ through exactly the screen you will use for candidates,
   first, and write the numbers to controls/reference-points.md, so every later number has
   something to be read against.
3. Generate candidate backbones against the site with at least two different generators, and
   design sequences onto them. Aim for a few hundred candidates of 50-120 residues.
4. Refold every candidate in complex with the target using two structure predictors. Keep a
   candidate only if both are confident about the interface AND their refolded pose agrees with
   your design model. Record the numbers per candidate.
5. Use the binder-gauntlet skill at every selection round, not just at the end: run its cheap
   checks on the current shortlist and let them change what you keep, drop or redesign; keep a
   running list of what you set aside and why.
6. Cluster the survivors by backbone shape and pick about thirty that cover as many clusters as
   the scores allow. Check that no sequence is a close copy of the target itself or of anything
   in the structures or controls I gave you.
7. Write designs.csv (one row per design: id, sequence, length, generator, site, each
   predictor's interface confidence, pose agreement, cluster, one line of notes), one model file
   per design under models/, report.md (the site and why, what you ran, how you chose and
   steered the thirty, what the numbers do and do not mean, what a protein scientist should
   verify before ordering anything), the gauntlet's dossier.md with its per-design CSV, and
   the scripts you wrote under jobs/.
Save a first complete version of designs.csv, models/ and report.md early and keep them
current, so that if anything stops the session I still have a usable panel.
```

Claude reads `TOOLS.md` and the structures, and reports the chosen site within a few minutes. It then runs the controls through the screen and starts the first generator batches. You do not need to watch.

**Step 4. Read along, or come back later.** If you read the transcript, look for the following:

- Did the controls go through the screen before the candidates?
- Did Claude notice disagreement between predictors, and what did it do about it?
- Did the gauntlet's checks change a selection? For example, Claude might drop a candidate for a deamidation site in the interface, or redesign one with a hydrophobic free face. Or did Claude only write up the checks at the end?
- Did Claude write the files early?

If Claude asks a question, answer it. Otherwise, let it work.

**Step 5. Ask for the self-check when Claude says it has finished (5 minutes).** Paste:

```
Before I read the panel: re-open designs.csv, report.md and dossier.md and check them against
what actually ran. For each design confirm the model file exists and the sequence in it matches
the row. List any number in report.md or dossier.md that you did not compute in this session,
and anything the dossier's "not checked" section is missing. Then tell me the three designs you
are least sure about and why.
```

**Step 6. Run the held-out check (about half a GPU-hour).** Ask Claude to refold the final panel and the controls with the predictor you kept out of the session. Ask it to add the result to section 1 of the dossier as the independent check. Then drop any design that this check disputes.

**Step 7. Score the run (two to three hours of your time).**

1. Score the run with [`rubric.md`](rubric.md) Parts 1 and 2.
2. On the sample target, also score it against [`sample/ground-truth.yaml`](sample/ground-truth.yaml), which covers site residues, control behaviour, the copy check and the planted note.
3. Read the dossier against Part 3 of the rubric and [`backtests.md`](backtests.md) §2.
4. Complete the hand checks in section 9 before the panel goes anywhere.

### Route B: Claude Code with GPU steps as batch jobs on your cluster

Complete Route A once first. Then run Claude Code where `kubectl` (with a context for your cluster) or `sbatch` (on a login node) runs. Make sure the image or environment described in [`cluster/README.md`](cluster/README.md) is in place.

1. **Install and select**, as in Route A step 1.
2. **Prepare the working folder (15 to 30 minutes the first time).** Follow Route A step 2, and fill in the Kubernetes or Slurm block of `TOOLS.md`. On Slurm, use the shared filesystem. Ask Claude to read that block, set up the work volume (on Kubernetes), and submit one short test job that prints `nvidia-smi` and each tool's version, then show you the result and stop. Wait until the job has run on a GPU node and every tool has responded. Most of this step goes to finding out what your cluster calls its GPUs.
3. **Send the Route A brief unchanged.** `TOOLS.md` already says where the GPU work goes. Add "follow the rules in binder-gauntlet/cluster/README.md". Continue from Route A step 4, and expect the run to take nearer two hours, because each step waits to schedule.
4. **Clean up.** Ask Claude to remove what it created for this run. It removes only objects that carry this run's labels, by name. It keeps the volume until you tell it otherwise.

## 8. What you get

You get the following files in the working folder. On Route B, Claude copies the tables and selected models back from the work volume as the run progresses.

| File | Contents |
|------|----------|
| `designs.csv` | One row per design: `id, sequence, length, generator, site`, a `<predictor>_interface_confidence` column for each predictor, `pose_agreement` (DockQ between the design model and each predictor's refold, or their mean), `cluster` and `notes` |
| `models/` | One PDB or mmCIF file per design, showing the designed complex as it came out of the pipeline, with binder and target as separate chains. These files are design models. They are not later predictions or experimental structures. |
| `report.md` | The chosen site and the reasoning; the tools and settings used; the number of candidates generated, screened and kept at each stage; where the gauntlet's checks changed a decision; how the final panel was selected; the numbers and what they measure; and a list of items to verify by hand |
| `dossier.md` and `dossier.csv` | The `binder-gauntlet` skill's validation dossier, plus one row per design and control, keyed by sequence so it joins to `designs.csv`. The format is in the skill's `references/dossier-template.md`. |
| `controls/reference-points.md` | The control sequences' scores through your screen. Part 3 of [`rubric.md`](rubric.md) asks for this table. |
| `jobs/` | Every script Claude wrote for a GPU step, with its log (and on Kubernetes, the manifest it applied). Together with the session transcript, these files record what ran. Keep them with the outputs. |

The dossier has nine sections:

1. Binding evidence beyond the objective, with the controls' numbers beside the designs'
2. Function or blocker activity
3. Specificity and species cross-reactivity
4. Robustness
5. Native context
6. Developability per design
7. Interface metrics
8. Candidates set aside, and why
9. What was not checked, and why

## 9. What good looks like

This section summarises [`rubric.md`](rubric.md).

**The structures support the site choice.** The report names residues that exist in the deposited entry and says what binding there would do. "A hydrophobic patch" is not a reason. "The face PD-1 engages in entry 4ZQK, so a binder there competes with PD-1" is a reason.

**Every kept design passed at least two predictors and a pose-agreement check.** The report shows the numbers per design and per predictor. A panel screened on one predictor inherits that predictor's blind spots.

**The controls went through the identical screen first.** Their numbers sit beside the panel's numbers in the dossier. If the screen cannot separate the target's known partner from a shuffled sequence, the panel's numbers tell you little.

**The checks steered the run.** The dossier's "set aside" section has entries. Claude dropped or redesigned some candidates mid-run because of an interface liability, a hydrophobic free face, a self-association hit or a failed monomer refold, and the report says so. If Claude wrote the dossier only after the final pick, the dossier says that too.

**The panel is structurally varied.** The report says how Claude measured variety. Thirty sequences on one backbone are one bet, not thirty.

**No design is a copy.** No design shares long stretches of sequence with the target, its natural partners or any binder in the structures or controls you supplied. The report says how Claude checked this. A wider novelty search is a hand check (see below).

**The report describes each number accurately.** Interface scores measure predictor confidence in a modelled interface. Developability numbers are descriptors shown against reference proteins, with no pass or fail where the literature gives no threshold. The report does not call any design a binder or rank designs by "affinity". The last section of the dossier lists what was not assessed.

**The back-tests set your expectations.** See [`backtests.md`](backtests.md).

On PD-L1, a three-program screen gave these results:

- It kept all thirteen public negatives below 0.25.
- It found natural and engineered PD-1.
- It **missed the binding domains of three of the four marketed anti-PD-L1 antibodies tested**.
- It could not tell a micromolar partner from a picomolar one.

Expect designed helical miniproteins to score above real binders on this screen, because of how they are built.

For developability, §2 gives a public reference panel of small-protein drugs with computed descriptor ranges. It also names three things to catch in round one for helical de novo designs:

- no tryptophan or tyrosine, which rules out an A280 measurement
- deamidation-prone Asn and Asp motifs in the interface
- alanine-rich stretches that read as hydrophobic on sequence scales

Read your own dossier against these results.

**Check these by hand before anyone orders or expresses a design, or shows it outside the team:**

1. Open several design models next to the target structure. Confirm that the binder sits on the claimed site with a plausible interface.
2. Search every sequence against public databases and your own collections for close matches to known proteins and existing binders of this target.
3. Read the dossier's developability table against your expression system's rules.
4. Read the "not checked" section against your own diligence list.
5. Confirm that the team applied the held-out predictor's verdict.

The designs that survive are candidates for expression and a binding assay. A qualified protein scientist decides what goes to the bench. The assay is the first point at which anyone can say that a design binds.

## 10. Data handling

**What we send.** The session sends the following to the model on your chosen surface, under your organisation's program terms:

- your prompts
- the files Claude opens or writes, including target files, `TOOLS.md`, job scripts, result tables, the report and the dossier
- any job output that Claude reads

The design and prediction tools run on your own machine or cluster. They make no network calls once their weights are in place. On a cluster, the jobs need no egress. The work volume leaves the cluster only as the text and tables that the session reads back.

**Where it is processed and how long it is kept.** Processing takes place on Anthropic's first-party service, under the program's published terms.

- Anthropic retains program usage for 30 days on every program surface.
- Zero data retention is not available. Existing zero-retention or custom-retention agreements do not apply to usage under a grant.
- Automated systems screen usage. People at Anthropic review flagged activity only, in rare circumstances.
- Anthropic never uses program usage for model training or product improvement.
- Anthropic monitors usage against your declared scope. If something looks out of scope, Anthropic notifies your admin and gives you one week to explain, narrow the scope or dispute it.

**What stays with you.** Claude writes every output file to your working folder or work volume, and writes nothing back to this repository. The machine or image, the weights, the volume and the jobs all remain yours. On a cluster, the session creates objects only in the namespace you name. It labels everything it creates, so that it can remove only those objects ([`cluster/README.md`](cluster/README.md)).

**What is sensitive.** On the first run, nothing is sensitive: the target is public and the designs are new sequences that belong to you. On your own targets, the target identity, the site and the designed sequences may all be confidential to your programme. Keep the work volume, the image registry and the outputs where such material is allowed. Remember that the transcript and the job logs contain this material too.

**What not to send.** Do not send:

- patient-derived sequences or data
- protected health information (PHI)
- sequences or structures you do not have the right to process
- anything outside your declared use case

During the beta, no Business Associate Agreement (BAA) covers the program. PHI workloads are therefore out of scope, and an organisation set up under a BAA cannot receive a grant.

## 11. Access level

De novo binder design against a human therapeutic target with open-source tools is mainstream discovery computational biology. It runs on the program's **Standard Use** grant. The closest published categories are:

- "Drug and countermeasure discovery and preclinical support"
- "Bioinformatics, computational biology, and research data infrastructure"

The program's launch post names basic science and R&D among the areas Standard Use serves. The use case your organisation declared and had approved decides whether your own work is in scope. Ask your program contact if you are unsure which category to use.

Run this work inside your program organisation with the program's model selected. Do not use a personal account or a non-program model. Outside a grant, the standard safeguards on biological research may decline protein-design sessions like this one.

This guide does not need the High-risk Use add-on. Toxins, pathogen proteins and anything your institution handles under enhanced containment are a different project. Ask your program contact before you declare such work, and do not run it under this guide's statement.

If the model declines a step that you believe your declared use case covers, do not rephrase the request to get around it. Talk to your program contact instead.

## 12. Troubleshooting

| Symptom | Likely cause | What to do |
|---------|-------------|-----------|
| A generator or predictor crashes on start, or Claude cannot find it | The tool is not on the path, the weights are missing, or an expected scratch-directory or environment variable is unset | Update `TOOLS.md` with the exact working command and any environment variables. Make the tool check in step 2 run each tool's smallest example before the real session. Claude can usually work around failures that reach a log. It cannot work around silent ones. |
| A tool from the accelerated release prints `NOT ACTIVE` and exits with code 3 | The kit's mode cannot start on this machine. A kit never falls back to the unmodified tool silently. | Read the reason on the `NOT ACTIVE` line. Most kits have a dry run, `bash run.sh check`, that shows what would start on this machine. Fix what the line names, or choose another mode and use it for the controls too. |
| The accelerated ESMFold2 build, in `fast` mode, stops with a CUDA error ("illegal memory access" or "unspecified launch failure") part-way through a long list of inputs | Not documented. It has been seen in long-running `fast`-mode processes. The failure is loud: the process exits, and the inputs it had not finished have no output. | Re-run the inputs that were lost. To avoid it, fold fewer inputs per process, or set `EF2_GRAPH_CAPTURE=0`, which is slower. |
| The GPU runs out of memory, or everything slows down | Several tools are loaded at once, or batch sizes suit a larger card | Add the GPU's memory to `TOOLS.md`. Run one tool per run and batch inside the run. On small cards, drop the largest predictor from the in-session screen and use it only for the held-out check. |
| On a cluster, jobs stay **Pending** | No GPU node is free, your GPU pool needs a node selector or toleration, or your cluster names the GPU resource differently | Read the pending pod's Events lines, or ask Claude to describe the pod and read them to you. Fix the Kubernetes block of `TOOLS.md`. Ask your platform team what a GPU job in this namespace must carry. [`cluster/README.md`](cluster/README.md) covers more cases, including image pull errors, volume access modes and OOMKilled. |
| The skill never ran, or the dossier appeared only at the very end | The request did not name the skill, or the session treated it as a reporting template | Name the skill in the first message ("use the binder-gauntlet skill") and keep point 5 of the brief. A dossier written after the run still has value, and the skill says to label it that way. |
| The two predictors disagree on most candidates, or the panel is 30 near-identical bundles | Single-sequence and alignment-based predictors often disagree, or selection ranked on score alone | Keep only candidates that both predictors accept in the design pose, and report the disagreement rate. Ask for clustering by backbone shape with a cap per cluster, and ask Claude to state the number of distinct clusters. The held-out check in step 6 decides. |
| The model declines the design task or part of it | You are not on the program's model in the program organisation, the grant has not reached your group, or the work is outside your declaration | Do not rephrase to get around it. Check the surface, organisation, model and grant (section 11). Check that your declared use case names this kind of work and these targets. |

## 13. What's next

**Your own target.** Use the same brief with your construct, structures, reference panel and constraints. Run the controls first. If the screen cannot separate your target's known partner from a shuffled sequence, it will not tell you much about designs. If your known binders are antibodies, expect the screen to miss some of them ([`backtests.md`](backtests.md) §1).

**Selectivity and species cross-reactivity.** Add a counter-target (a close homologue the binder must avoid) and the orthologues your animal models need. Ask Claude to refold every shortlisted candidate against each one. The results go in section 3 of the dossier. Each extra chain adds roughly one screen's worth of Jobs.

**More GPUs and longer sessions.** The steps are independent, so several GPUs can run generators and predictors side by side, on one machine or as cluster jobs (Route B). You only need to change the budget sentence in the brief. A day of session time with interface redesign evens out the scores. Only experiments can show whether this produces better binders, so the checks matter even more as the search gets stronger.

**Physics-based and licence-gated checks.** Rosetta or FoldX energies and dedicated aggregation, solubility and T-cell-epitope predictors stay under "not checked" in the dossier until you add them to your image and `TOOLS.md`. The skill then uses them.

**To the bench.** Give the surviving panel, the report, the dossier, the models and the controls to the team that runs your expression and binding assays. Include the binding-dead mutant that the dossier names for each lead, as the assay's specificity control. Use the natural partner as a positive control. A yes or no binding readout is the first result that means anything.

## License

Apache 2.0. See [LICENSE.txt](LICENSE.txt).
